Make AI agents your unfair advantage

With Claude, you can build AI agents that plan, act, and collaborate more effectively.

Get superior reasoning and human-quality responses.

Leading model for AI agents

Claude is more advanced than other AI agents in AI agent scenarios from customer support to coding.

AI agents with a human touch

Claude’s conversational style leads to true collaboration between AI agents and users.

Integrate Claude’s powerful AI capabilities into your apps and deliver production-grade agents faster.

Existing prompt

Classify all customer support tickets into the most relevant category. Here is the list of categories to choose from: {{CATEGORY_LIST}} Here is the content of the support ticket: {{TICKET_CONTENT}}

What would you like to improve?

Please include a rationale for the classification.

You are an AI assistant specialized in classifying customer support tickets. Your task is to analyze the content of a given ticket and assign it to the most appropriate category from a predefined list. You will also provide reasoning for your classification decision.

First, let’s review the available categories:

<category_list>
{{CATEGORY_LIST}}
</category_list>

Now, here is the content of the support ticket you need to classify:

<ticket_content>
{{TICKET_CONTENT}}
</ticket_content>

Please follow these steps to complete the task:
– Carefully read and analyze the ticket content.
– Consider how the content relates to each of the available categories.
– Choose the most appropriate category for the ticket.
– Provide a detailed explanation of your reasoning process.

Use the following structure for your response:
<classification_analysis>
In this section, break down your thought process:
– Quote the most relevant parts of the ticket content.
– List each category and note how it relates to the ticket content.
– For each category, provide arguments for and against classifying the ticket into that category.
– Rank the top 3 most likely categories.
</classification_analysis>

<classification>
<category>Your chosen category goes here</category>
<reasoning>A concise summary of your reasoning for choosing this category</reasoning>
</classification>

Remember to be thorough in your analysis and clear in your explanation. Your goal is to provide an accurate classification with well-supported reasoning.

Deliver more effective
AI agents

  • Build agents and workflows with our API
  • Test and refine prompts in the Workbench
  • Build frontier capabilities into your agents
  • Empower any developer to build AI agents

Collaborate with Claude on coding tasks

Claude Code is an agentic tool. Developers work with Claude directly from their terminal, delegating tasks from code migrations to bug fixes.




  • “You can just throw Claude Fable 5.2 at new, ambiguous systems it has never seen before, and it will figure out how to actually work within them. It’s almost like an incident commander that can send out faster models to get quick signals and coordinate, which removes that burden from me as an operator.”

  • “The model is in my head. It understands the intent behind every prompt I’ve given it. I haven’t had to say ‘No, I meant…’ a single time. Projects we’ve been pushing along with other models for weeks got finished and approved by our teammates in a few days with Claude Fable 5.2, and the humans reviewing its code had less to say.”

  • “I had Claude Fable 5.2 run a 10–12 hour security audit. It sent out about 170 reviewer agents and came back with a write-up, fix pull requests and a policy proposal. It works until the job is actually complete instead of stopping at a plausible checkpoint. Its self-correction and honesty about gaps impressed me. At high effort, I’d use this over what I run today for long unattended audits and doc-heavy work.”

  • “An example of a long, multi-step task we’d give Claude Opus 5.6 is a credit committee review. In one of our eval tasks, from a one-line prompt, Opus 5.6 read a loan’s full amendment chain, including an amendment filed only as an exhibit. It caught where the company’s filings disagreed with the credit agreement, details Opus 5.5 missed.”