Claude for commerce

Win the sprint to holiday season this year

Claude helps retail, travel, telecom, and entertainment companies build and deploy consumer and merchant AI agents in your app, connected to your systems, in weeks.

How commerce companies use Claude in agents

8 live demos

Consumer agent 01 / 08

Budget to basket in one conversation

Retail and marketplace consumer demo preview

Retail and marketplace

A shopper asks for a home office setup for under $800. Your agent searches the catalog, weighs the trade-offs, and builds the cart. It remembers details like a small apartment with no storage for next time.

Holiday revenue this year, not next

Speed up production with an easy setup. Fork the repo to choose your agent type, industry, and how to build. Go live before code freeze to capture this year's holiday traffic in weeks.

Bigger baskets on your storefront

Shoppers get help finding, comparing, and deciding inside your app, then check out without going to a marketplace or third-party assistant. Your relationships stay yours.

More GMV per seller, with the team you have

One merchant agent covers the ground that used to take a few operators: catching price drift, keeping your catalog current, or drafting promotions. Sellers grow revenue, not the team.

Enterprise safety on every token

Safety patterns running today's largest commerce agents are built in: pricing and availability accuracy, cart and refund authority limits, and escalation to a human.

An open blueprint for commerce agents on Claude

Our best practices from commerce teams in one forkable repo: two agents, four vertical implementations, and a Claude Code plugin to wire it to your own catalog.

The same architecture, tools, and setup with an intuitive presentation layer for customer-facing and internal agents. Pick the skills you need, tuned to your industry.

Consumer agents

Embed a conversational layer in your app to help customers move from intent to your cart.


Skills

  • Catalog search and discovery
  • Planning and shopping lists
  • Cart actions and checkout
  • Customer care
  • Personalization and memory

Merchant agents

Run store operations through internal agents so merchants can question performance.


Skills

  • Sales analytics and insights
  • Catalog and inventory management
  • Promotions
  • Campaign management
  • Personalization and memory

Flexible ways to build your commerce agent, fitted to the way you work. The repository comes with reference implementations for building each agent using Claude’s frameworks.

Messages API

Direct model access for full control over your agent loop.

Claude Agent SDK

The same agent loop and tools that power Claude Code, in Python or TypeScript, for teams that want to build the harness themselves.

Claude Managed Agents

Build production agents with a composable suite of APIs, without managing infrastructure.

Claude Code plugin

Use the plugin to take the blueprint and your chosen reference implementation and start building in Claude Code. Available in the repo.

About the offering

It's an open reference implementation, not a supported product. You fork the repository and own what you build from it. Anthropic doesn't maintain it or accept contributions, and there's no service level agreement on the reference code itself.

No. Claude is your intelligence layer, not a storefront or checkout. We're not interested in owning catalogs, supply chain, or the last mile, and there's no advertising or paid placement of Claude in any agent you build. Your relationships stays yours.

The four reference implementations are starting points. Retail, travel, telecom, and entertainment ship with the repository, and the agent pattern isn't limited to any of them.

No. The setup flow walks through where the agents run, which systems they connect to, and which workflows you want to change. Start with the skills that match your surface and leave the rest.

Fork it, run it, and ask Claude Code to make it yours.