Build AI support agents with a more human touch

With enhanced reasoning and a human-like tone, Claude uses your internal knowledge to take relevant action across systems and tools.

Start building
Contact sales
logologo
logologo
logologo
logologo
logologo
logologo
logologo
logologo
logologo
logologo

Transform support 
experiences with Claude

Claude listens carefully, follows instructions precisely, 
and thinks through complex problems.

Help customers faster 
with intelligent 
conversation routing

Deliver personalized 
responses in any language, across any channel

Cut resolution times and support costs while increasing customer satisfaction‍

Get to production faster with 
the Claude Developer Platform

One platform to build, test, and iterate on your AI deployment.

View prompt

You are an AI assistant specialized in classifying customer support tickets. Your task is to analyze the content of a given ticket and assign it to the most appropriate category from a predefined list. You will also provide reasoning for your classification decision.

First, let's review the available categories:

<category_list>
{{CATEGORY_LIST}}
</category_list>

Now, here is the content of the support ticket you need to classify:

<ticket_content>
{{TICKET_CONTENT}}
</ticket_content>

Please follow these steps to complete the task:
– Carefully read and analyze the ticket content.
– Consider how the content relates to each of the available categories.
– Choose the most appropriate category for the ticket.
– Provide a detailed explanation of your reasoning process.

Use the following structure for your response:
<classification_analysis>
In this section, break down your thought process:
– Quote the most relevant parts of the ticket content.
– List each category and note how it relates to the ticket content.
– For each category, provide arguments for and against classifying the ticket into that category.
– Rank the top 3 most likely categories.
</classification_analysis>

<classification>
<category>Your chosen category goes here</category>
<reasoning>A concise summary of your reasoning for choosing this category</reasoning>
</classification>

Remember to be thorough in your analysis and clear in your explanation. Your goal is to provide an accurate classification with well-supported reasoning.

Built for developers

  • Build faster with pre-built cookbooks and guides
  • Improve and evaluate your prompts with the Workbench
  • Optimize for intelligence and cost with prompt caching

See what customer experience 
teams are saying

“With Claude, we’re not just automating customer service—we’re elevating it to truly human quality. This lets support teams think more strategically about customer experience and what makes interactions genuinely valuable.”

Fergal Reid, VP of AI

“Anthropic provides exceptional support, giving us direct access to expert researchers who help us get the most out of Claude. Our close partnership has been instrumental in pushing output quality for our customers.”

Nhung Ho, Vice President of AI

“Claude performed so well that we’re reevaluating our entire model infrastructure. The reasoning capabilities are significantly better, and the conversational tone feels much more natural even out of the box.”

John Wang, Co-founder

“We think Claude will help Coinbase build solutions for different customer segments and bring a billion customers to the crypto economy.”

Varsha Mahadevan, Senior Engineering Manager

“Businesses will use generative AI, Q included, to tackle ambiguous and highly-fluid self-service use cases. This enables human agents to focus on complex issues that require expertise, enhancing customer satisfaction and employee development.”

Jack Hutton, Principal Product Manager for Amazon Q in Connect

“Claude Sonnet delivers the best accuracy, which is crucial for our highly sensitive use cases like refunds and cancellations.”

Chyngyz Dzhumanazarov, Co-founder and CEO

“Claude fundamentally changes what’s possible in automated customer care. The ability to have nuanced, context-aware conversations through secure enterprise channels opens up entirely new possibilities for how companies and customers interact.”

Michael Griffiths, Senior Director of Data Science

“Claude is uniquely skilled at understanding and following intricate, multi-step processes with high accuracy. It can navigate the nuanced business logic of each company’s support processes, while catching potential errors before they happen.”

Ashwin Sreenivas, CTO and co-founder
Prev
Next

Everything you need to succeed with Claude