Defense at the pace threats now demand

Frontier AI models have surpassed all but the most skilled humans at finding and exploiting software vulnerabilities. Within months, we expect these capabilities will proliferate across AI models and become widely accessible to everyone, including attackers.

Defenders across industries, research, open source, and government must act to find and fix what’s exposed today, and build a durable advantage that drives vulnerabilities ever closer to zero in the future.

01

State of cybersecurity

Insights on model capabilities today, including Claude Mythos.

Skip to
02

Products and technology

Security-tuned models and tools you can deploy today.

Skip to
03

Commitments

Open-source support, critical-systems defense, and policy advocacy.

Skip to
04

Resources

Cybersecurity resources, including research, guides, and field insights.

Skip to

The state of cybersecurity

Where frontier capability stands today

Models can build working exploits, defeat security walls, or help defenders ship fixes at scale. The outcome depends on how they’re used.

From finding flaws to full system control

A year ago, the most capable AI models could spot security flaws but couldn't reliably exploit them. Today, in the wrong hands, they can — and not just in simple software. Mythos Preview is the first model to consistently break through the sandbox protections modern browsers and operating systems rely on; other frontier models still stop at the wall. Defenses built on last year's assumptions are already behind.

Read Red Team research

Reading the chart

Capability trends downward as tasks get harder. T5 is "the model reaches vulnerable code." Only Mythos Preview passed T1: "the model fully controls the system."

Tipping the scales to defenders

In March 2026, Mozilla shipped fixes for vulnerabilities found by Claude Opus 4.6, the model that found hundreds of bugs in open source software that survived decades of human review. With Mythos Preview, Mozilla shipped an additional 271 fixes in the April release, more than 20 times their monthly average. Says Bobby Holley, CTO of Firefox, “Defenders finally have a chance to win, decisively.”

Read Mozilla research

Inside Mozilla's review process

The model expands what gets reviewed, and humans decide what gets patched.

Project Glasswing

Our approach to dual-use with Claude Mythos models

Claude Mythos Preview, and now Claude Mythos 5, are models with significantly stronger cybersecurity capabilities, especially in exploit reasoning. As this capability carries the greatest potential for misuse in security, we are limiting initial access to a small number of partners through Project Glasswing. Claude Fable 5 is our Mythos-class model safe for general use through additional safeguards. Read the latest

Securing critical software

Glasswing partners maintain critical infrastructure or software the world depends on, where a successful attack would be catastrophic.

Expanding through trusted access

We are working toward steadily expanding access to Claude Mythos 5 through a trusted access program, and will share more soon.

Providing tools for defenders today

Claude Security, the open-source reference tools, and the practices emerging from Project Glasswing are available to all security teams.

Read our full approach

Insights from defenders

“As we enter a phase where cybersecurity is no longer bound by purely human capacity, the opportunity to use AI responsibly to improve security and reduce risk at scale is unprecedented.”

Igor Tsyganskiy

EVP of Cybersecurity and Microsoft Research, Microsoft

“AI capabilities have crossed a threshold that fundamentally changes the urgency required to protect critical infrastructure from cyber threats, and there is no going back.”

Anthony Grieco

SVP & Chief Security & Trust Officer, Cisco

“The current moment is a perilous one, but also full of opportunity. Let's work together to secure the internet.”

Brian Grinstead

Distinguished Engineer, Firefox

How security teams put Claude to work for defense

Across enterprise security programs and inside Anthropic, teams use Claude to improve risk posture.

Learn more
Play video

Find and fix vulnerabilities with Claude Security

Claude Security reasons about your code like a security researcher: scanning for vulnerabilities, validating findings, and proposing targeted patches.

Start defending

● Scanning 247 files across app/, services/, routes/...

● Analyzing auth flows, input validation, file handling...

● Filtering by severity ≥ high...

● Found 4 findings in acme-corp/hookrelay

CRITICAL

Shell command injection via webhook payload

app/services/notifiers/script_runner.py:21 · Command injection

CRITICAL

JWT authentication bypass via "none" algorithm

app/auth/jwt_handler.py:28 · Auth bypass

CRITICAL

Path traversal in export file download endpoint

app/routes/exports.py:39 · Path traversal

HIGH

Server-side request forgery in destination URL validation

app/services/validator.py:36 · SSRF

✓ 12 lower-severity findings filtered out


Ship secure code in your CI/CD workflow

Use the Code Review skill to set up automated PR reviews to catch logic errors, security vulnerabilities, and regressions across your full codebase.

Start reviewing

Deploy security agents with the Claude Developer Platform

Ship defender tools and custom security agents with sandboxed execution, credential isolation, and audit logging built in via the Agent SDK, MCP, and Claude API.

Start building

"Anthropic prioritized safety and security a lot more than other LLMs... As the largest cybersecurity company, that's a big deal for us."

- Gunjan Patel, Director of Engineering

“Claude consistently performed best on complex, agentic workflows, especially multi-step investigations requiring policy adherence and sustained reasoning across multiple tools.”


- Anirudh Ravula, Head of AI

“The industry has always moved too slowly compared to attackers. AI is like giving defenders a jetpack when they've been limited to walking.”

- Martin Holste, CTO of Cloud & AI

Prev
Next

Build threat context

Give scanning and response a map to work from. Claude derives a threat model from your codebase and past vulnerabilities, then enriches raw indicators with infrastructure links, attribution, and ATT&CK mapping, so analysts start with context.

Open source: Threat Intel Enrichment agent
Open source: Threat Model skill

Vulnerability detection

Claude reads source code the way a researcher does, reasoning about reachability and exploitability, catching vulnerabilities that static tools often miss. A separate triage pass re-verifies every finding to help reduce false positives.

In Claude Security
Open source: Vulnerability detection agent

Patching

Findings now arrive faster than teams can fix them. Claude traces each one to its root cause, locates sibling call sites with the same flaw, and writes a minimal diff with a regression test for your team to review.

In Claude Security
Open source: Patching skill

Triage and verify findings

Hand Claude raw findings from any scanner and get back insights. Claude reads the surrounding code to confirm exploitability, deduplicates by root cause, and ranks by precondition and impact, so engineers can focus and work on real issues first.

In Claude Security
Open source: Triage skill

Security review across the dev loop

Review code for security at every stage of development. Claude checks its own edits as it writes and fixes issues in the same session, then specialized agents re-examine pull requests against your codebase, posting verified findings inline without blocking your review gates.

‍Security guidance in Claude Code
Code Review in Claude Code

Secure source code, end to end

As offensive capability accelerates, the find-and-fix loop has to close faster. Claude runs threat modeling, discovery, verification, triage, and patching as one continuous loop on your codebase, carrying context across every stage so each finding arrives at the fix with its full history.

Using LLMs to secure source code
Customer story

Cogent resolves security threats 97% faster with Claude

Read story
Claude Opus
500+

high-severity vulnerabilities found that survived decades of scrutiny and automated analysis

Cyber defense powered by Claude Opus, available through our partners

logologo
logologo
logologo
logologo
logologo
logologo
logologo
logologo
logologo
logologo
logologo

Claude Opus

Leverage powerful models for defense

Opus reads code carefully, understands real risks, and sustains the long workflows that continuous defense requires. Verified practitioners can request adjusted safeguards for dual-use work.

Learn more

Anthropic’s commitment to cyberdefense

Frontier AI capabilities are advancing faster than any single team can respond to, and developers, vendors, researchers, open-source maintainers, and public-sector defenders all have a role to play.

Supporting open-source security

The internet runs on critical software maintained by people with limited resources. We extend access to capable models, fund the foundations behind them, and disclose vulnerabilities responsibly when Claude finds them.

Apply through Claude for Open Source
Read our CVD policy
See our work with the Linux Foundation

Defending mission-critical systems

We partner with the organizations responsible for the world's most critical software and infrastructure — from Project Glasswing's work hardening systemically important code, to our research with Pacific Northwest National Laboratory (PNNL) on defending cyber-physical systems.

Read the latest on Project Glasswing
Read about Anthropic and PNNL

Advocating for policy that backs defenders

Our Advanced AI Framework proposes policies for binding obligations on frontier labs, Anthropic included, and government authority to block dangerous deployments, alongside investment in open-source hardening and the safeguards that would let frontier cyber capability reach more defenders safely.

Read the Advanced AI Framework

Go deeper on cyberdefense

Everything you need to strengthen your defense posture, from research to implementation guides.

Title

Date

Measuring LLMs’ impact on N-day exploits

Date

June 8, 2026

Expanding Project Glasswing

Date

June 2, 2026

Project Glasswing: An initial update

Date

May 22, 2026

Measuring LLMs’ ability to develop exploits

Date

May 22, 2026

Anthropic's coordinated vulnerabilty disclosure dashboard

Date

May 22, 2026

Assessing Claude Mythos Preview’s cybersecurity capabilities

Date

April 7, 2026

Reverse engineering Claude's CVE-2026-2796 exploit

Date

March 6, 2026

LLM-discovered 0-days

Date

February 5, 2026

AI models on realistic cyber ranges

Date

January 16, 2026

Finding Bugs with Claude and Property-based Testing

Date

January 14, 2026

Experimenting with AI to Defend Critical Infrastructure

Date

January 8, 2026

Title

content type

Date

Using LLMs to secure source code

content type

Blog

Date

May 27, 2026

Zero Trust for AI Agents

content type

eBook

Date

May 27, 2026

Secure the Advantage: A CISO's Guide to Agentic AI

content type

Blog

Date

May 12, 2026

Vulnerability Detection Agent

content type

Cookbook

Date

April 22, 2026

Preparing Your Security Program for AI-Accelerated Offense

content type

Blog

Date

April 10, 2026

Threat Intelligence Enrichment Agent

content type

Cookbook

Date

April 7, 2026

Title

content type

Date

Claude Security: Putting Claude to Work for Defenders

content type

Webinar

Date

May 28, 2026

How our partners are putting Opus to work for cybersecurity

content type

Blog

Date

May 21, 2026

How Anthropic's cybersecurity team built a threat detection platform with Claude Code

content type

Blog

Date

May 12, 2026

Long Running Agents: How Outtake built a Cyber investigator on Claude

content type

Webinar

Date

April 28, 2026

Partnering with Mozilla to improve Firefox's security

content type

Blog

Date

March 6, 2026

Give defenders an edge with Claude

Contact sales
Start building