Claude enterprise solutions

The frontier, on every desk

Put Claude to work across your organization. Help everyone think deeper, do more, and build securely.

Trusted by the world’s leading organizations

“With this partnership, Allianz is taking a decisive step to address critical AI challenges in insurance. Anthropic's focus on safety and transparency complements our strong dedication to customer excellence and stakeholder trust.”

90% week-over-week growth company-wide deployment, with rapid global adoption

Industry:
Insurance
Company size:
Large
Product:
Claude Platform
Location:
EMEA

“Slack’s close collaboration with Anthropic has helped our Engineering and Product teams accelerate prototyping and model testing.”

97 minutes per week saved by the average user through summarization and recap features

Industry:
Software
Company size:
Large
Product:
Claude Platform
Location:
North America

“Through using Claude, we’ve saved millions, which we have reinvested in upskilling our customer support agents. We’ve empowered our agents to focus on those more complex issues that really require human care.”

87% reduction in customer support time

30% more accurate teams making sharper calls

Industry:
Transportation
Company size:
Large
Product:
Claude Platform
Location:
North America

“As AI becomes the interface for decisions, trust becomes the standard. Moody’s decision-grade connected intelligence is key to unlocking AI for high‑stakes credit and compliance decision‑making.”

1,200× faster credit memo prep time cut from 40 hours to 2 minutes with Claude-built agents

Industry:
Financial services
Company size:
Large
Product:
Claude Platform
Location:
North America

“We saw 12 hours of prototyping work collapse into about 20 minutes. Then your whole team can jump in and refine it together.”

30+ concurrent agent tasks from a single task board

97% reduction in prototyping time

Industry:
Software
Company size:
Large
Product:
Claude Managed Agents
Location:
North America

“In a highly regulated industry, we can't just throw our data and information into a large language model and hope for the best. Our conversations with Anthropic really guided in the ways we can securely use Claude for planning, for strategic tasks, for code generation.”

1000x clinical study documentation down from 10 weeks to 10 minutes

Industry:
Life sciences
Company size:
Large
Product:
Claude Code
Location:
Europe

1 of 6

Built on leading models

Claude is a leader on reasoning, coding, and analysis benchmarks. The same frontier models power every surface, from business apps to developer tools.

No model training by default

Your prompts, data, and results are not used to train our models by default. Review our data practices at the Trust Center.

Flexible by design

Pick the products and platform that are right for your teams, whether you’re collaborating with Claude at work or building your own products and offerings.

Made to pass security review

The security, compliance, and admin controls your organization needs.

*Data retention controls and audit logs are currently available on Claude Enterprise only.

  • Single sign-on (SSO/SAML) and domain capture

  • SOC 2, ISO 27001, GDPR, and CCPA compliance

  • Usage analytics and reporting

  • Directory sync (SCIM)

  • Spend controls

  • Data retention controls*

  • Compliance API

  • HIPAA-ready offering

  • Audit logs and OpenTelemetry monitoring*

  • Role-based access control

Deploy Claude to your workforce or build it into your products.

Claude Enterprise

Give every employee secure access to Chat, Claude Cowork, Claude Code, and your company's connectors. Get the admin controls, management, and visibility your IT and security teams need.

Claude Platform

Access the Claude API to power new experiences, ship production-grade agents, and integrate Claude into the workflows and applications you're building.

Code faster across your enterprise stack

Build, debug, and ship using natural language from your terminal, IDE, Slack, or the web. Claude Code works wherever your team does.

Tailor Claude to your business

Connect to Gmail, Google Drive, Slack and more to give Claude context from across your stack. Use Claude directly inside Microsoft 365 or with Google Chrome.

Prompt

Audit our use of the deprecated legacy-auth library across the monorepo. Generate a migration plan to move all 47 services to auth-v2, prioritized by risk and ordered by dependencies.

✻ Migration plan: legacy-auth → auth-v2

  Audited 47 services, 312 call sites, 8 distinct usage patterns.

  Recommended order

    Phase 1 — Low risk (weeks 1–2, 12 services)
      Internal admin tools with no external dependencies. Safe to validate the auth-v2 codemod and surface unknown patterns.
    Phase 2 — Leaf services (weeks 3–5, 18 services)
      No downstream consumers in the dependency graph. Failures stay contained; single staged rollout per service.
    Phase 3 — Core services (weeks 6–9, 17 services)
      Auth-critical paths with downstream impact. Requires feature flags, shadow traffic comparison, and per-team rollback plans.

  Risk callouts

    payments-api — blocker
      Uses undocumented legacy-auth.signWithRotation() not present in auth-v2. Needs design discussion before migration.
    mobile-bff — needs review
      Integration tests pinned to legacy-auth response format. Token envelope changed (token.claims → token.payload); 23 fixtures to update.
    identity-gateway — coordinated cutover
      Sits in front of 31 of 47 services. Recommend cutover at the Phase 2 → 3 boundary with a 48-hour dual-write window.

  Suggested next steps

    1. Open an RFC for the signWithRotation equivalent in auth-v2.
    2. Run the codemod against Phase 1 services, one PR per service.
    3. Add a CI check that fails on new legacy-auth imports in week 2.
    4. Schedule identity-gateway cutover with platform for week 5.

Engineering

  • Convert project requirements into technical specifications
  • Design system architecture and component interactions
  • Troubleshoot errors and runtime issues
  • Identify code optimizations and performance improvements

Enterprise

Get started today. Includes Enterprise security and compliance, chat, Claude Code, Cowork, connectors, SSO, directory sync (SCIM), audit logs, and more.

US$20 + tax

Per seat / month, billed annually.
Usage is charged at API rates, based on what your team uses. Annual commitment required. Minimum 20 seats.

Usage limits (opens in new tab) apply. Prices shown don’t include applicable tax. Price and plans are subject to change at Anthropic's discretion.

Give developers access to the API to build AI-enabled products, services, and agents.

Primitives

Building blocks to integrate Claude, including the Messages API and tools, with full control over every layer.

Harnesses and infrastructure

Everything you need to ship production-grade agents, including Claude Managed Agents.

Operating system

Controls to deploy and manage agents across your organization, including authorization, governance, and observability.

Build on your own

Launch your own generative AI-enabled products with:


  • Access to all Claude models
  • Usage-based tiers
  • Automatically increasing rate limits
  • Pay-as-you-go pricing
  • Self-serve deployment through the Claude Console
  • Prompting guides and developer docs

Get extra support

Need custom rate limits or hands-on help? Contact our sales team for:


  • Anthropic-supported onboarding
  • Custom rate limits
  • Billing via monthly invoices
  • Prompting support
  • Deployment support

Security and compliance

No. Your inputs and outputs are not used to train our models by default. Review our data practices at the Trust Center (opens in new tab).

Enterprise is built for organizations with real compliance obligations:

  • Identity and access — SSO and domain capture, directory sync (SCIM) and JIT provisioning, and role-based access control. Admins define groups, roles, and capabilities to govern exactly which people can use which products and connectors.
  • Visibility and logging — audit logs, a Compliance API for programmatic access to activity logs, chats, files, and projects, OpenTelemetry, and an Analytics API for aggregated adoption and engagement data. Both feed the DLP, SIEM, and monitoring tools your security team already runs.
  • Data controls — custom data retention, customer-managed encryption keys, and US-only inference.
  • Network controls — IP allowlisting and network-level access control, which prevents access to personal or non-corporate Claude instances from enterprise networks.
  • Connector governance — admins approve which connectors are available org-wide and set per-tool permissions. Connectors respect the permissions users already have in the underlying systems.

Yes, for both the Claude Platform and Claude Enterprise. Claude Platform: Healthcare customers can sign a BAA with no Zero Data Retention requirement. The HIPAA-ready feature set in the Messages API includes prompt caching, web search, and structured outputs, with coverage expanding over time. Claude Enterprise: HIPAA-ready configuration is available with a BAA from Anthropic. Once enabled, your organization can process Protected Health Information (PHI) through Claude in accordance with HIPAA.