Claude for financial services
Your financial competitive edge, from signal to decision
Claude helps leading financial institutions across banking, insurance, asset and wealth management, and fintech improve how they serve clients and markets and manage risk.
“Claude Fable 5 delivers more capable engineering in fewer turns than prior models—handling the complex multi-agent workflows our employees run daily in Claude Code.”
“Claude Fable 5 is the strongest finance-first model we've tested, both on general finance and reasoning. It's a notable step up.”
“Claude Fable 5 aced our trading-analysis evaluations nearly across the board: factual lookup, conceptual reasoning, root-cause analysis, expected-value analysis. We haven't seen this kind of performance before.”
“What stands out about Claude Fable 5 isn't just that it can execute multi-step workflows, but how little friction there is along the way. Compared to other models it also showed an emergent ability to pull complex data and perform with an efficiency that wasn't previously possible.”

“Claude Fable 5 beats Opus 4.8 on our everyday spreadsheet suite at every effort level — and it does it with fewer turns, finishing runs 25–30% faster.”
“Our investment professionals live in data and analytical models, and Claude for Excel meets them there. Analysts are using it to build and update coverage models, separate signal from noise, and pressure-test their work — all with a step-change in efficiency.”
“FIS sits at the center of how money moves for thousands of financial institutions worldwide. When we began to build AI agents, we knew we needed a provider we could trust. Anthropic was the clear choice. Together we're building an agent that compresses AML investigations from days to minutes, with credit decisioning, fraud prevention, and deposit retention agents to follow. FIS clients won't need to build this infrastructure themselves. It's already here.”
“With Eliza and Claude, we’re giving processes new digital employees who work the case end to end.”
“Carlyle has adopted Claude as a key part of our AI technology stack because of its strong coding capabilities, agentic reasoning, and continual advances in both the underlying models and key features. Claude is a core tool for delivering value across our firm from investing to operations to portfolio management.”
“Claude compresses and enhances the work before the meeting so each and every meeting is more impactful — prep time has been transformed into idea time, with faster workflows, richer client insights, and new use cases we didn’t anticipate.”
“Since we started introducing personalized Claude and Claude Code assistants, we have seen significantly elevated levels of engineering excellence and meaningful improvements in productivity. We are pleased to be delivering value by putting AI to work in advancing the company’s strategic innovation priorities of extending our advantage in risk expertise; providing great experiences for our customers, distribution partners and employees; and optimizing our productivity and efficiency.”
“Enterprise AI only works when it can verify who it is acting on. The world’s largest financial institutions rely on Dun & Bradstreet’s Commercial Graph and D-U-N-S® Number as the global standard for business identity and relationships: foundational to decisions from underwriting to customer acquisition. Bringing this into environments like Anthropic’s Claude ensures that AI systems and agents operate on verifiable data, understand real-world connections, and deliver the deterministic, auditable outcomes required in financial workflows. In parallel, D&B team members are using Anthropic’s Claude in their own workflows and continuing to explore how leveraging business intelligence with Claude can bring value to clients in new ways.”
“Investors need AI they can trust — and trust starts with the data behind it. Morningstar and PitchBook bring decades of independent, analyst-backed intelligence to Claude, so users aren’t just getting faster answers. They’re getting better ones. Together, we’re building the intelligence layer that powers smarter decisions across public and private markets.”
“Our clients — institutional investors, asset managers, hedge funds, and banks — increasingly want to run AI-assisted workflows directly against select sets of FactSet data. Partnering with Anthropic lets us bring Claude into a hosted programmatic environment where they can reason over our foundational market data, research, and analytics in the tools they already use. Internally, firm-wide Claude Code adoption across our engineering org is accelerating how quickly we can ship those capabilities.”
“Citi chose to leverage Claude as part of its AI powered Developer Platform because of its advanced planning and agentic coding capabilities, focus on safety and reliability, and compatibility with our workloads.”
“Working with Anthropic goes beyond deploying another AI tool—it’s about partnering with a company that understands the complexity that financial services requires. Claude excels by seamlessly integrating multiple data sources and automating workflows that previously consumed significant time. We’re collaborating with Anthropic to digitize workflows across our Capital Markets platform, ensuring our teams can dedicate more time to strategic thinking and relationship building that drives client growth.”
“With our GenAI-ready data offerings, we continue to support our customers in their AI evolution—enriching our data via a semantic layer and delivering it through Model Context Protocol (MCP) servers and Smart APIs. Our partnership with Anthropic makes Moody’s vast data estate—including ratings, research and public and private company information— accessible directly where our customers are innovating.”
“What we’ve valued about Anthropic is not just their powerful models, but how they’ve positioned them for enterprise needs. When I talk with customers about AI, data privacy is always their first concern—it’s the critical foundation we have to address before we can even begin discussing capabilities.”
“75% of our engineers now save 8 to 10+ hours every week using our open source AI agent for creating SQL queries (codename goose)—accelerating velocity and cutting down on busywork. For the tasks we care about measuring specifically, the Claude family has performed the best.”
“Anthropic’s multi-cloud solution stands out for its scale, performance and security, aligning with our operational needs and customer expectations. It exceeded our performance benchmarks and met all our security requirements, making it the ideal solution. We think Claude will help Coinbase build solutions for different customer segments and bring a billion customers to the crypto economy.”
“LSEG has a long-established reputation for our open, partnership approach and meeting our customers wherever their workflows are taking place. Secure, enterprise grade AI applications, such as Claude, are expanding the opportunities for LSEG to build deep partnerships with customers.”
Claude processes data, runs complex analyses, and generates models and reports in minutes. It cites its sources so teams can check the work to build infrastructure your teams trust.
Trusted AI for finance
Anthropic holds SOC 2 Type II and ISO 27001 certification. Safety is trained into the model, and Claude can link figures and claims back to the underlying data and documents so teams can verify work before they act.
Performance at market speed
Claude performs strongly on financial reasoning benchmarks and works natively inside Excel and PowerPoint to read formulas, edit slides, and process data. It includes pre-built integrations with LSEG, FactSet, S&P Global, Morningstar, and more.
Your partner in financial transformation
Access a dedicated FSI solutions team, flexible deployment across AWS, Google Cloud, and Azure, and SI partnerships for enterprise rollout.
See how teams across banking, insurance, and asset management are putting Claude to work.
Prompt
Build a valuation summary slide for the Meridian acquisition using the attached CIM and peer financials. Include peer median and Meridian multiples for EV/Revenue and EV/EBITDA, an implied valuation range across comps, DCF at 10-12% WACC, and precedent transactions. Show current share price vs. implied midpoint with upside, and flag where Meridian sits in the 52-week range. Format for our standard pitch book template in PowerPoint.
Pitch materials for investment bankers
Build pitch books, comps tables, and CIMs directly in PowerPoint and Excel. Claude assembles the analysis and formatting while you control the narrative and valuation calls. Best for investment banking.
Credit underwriting for commercial bankers
Draft credit memos and underwriting models directly in Excel. Claude pulls spreads, runs ratios, and structures the writeup while you own the credit decision. Best for commercial banking.
Portfolio reporting for asset managers
Asset management teams can generate IC memos, performance decks, and portfolio reviews from your holdings data. Claude synthesizes positions and attribution while you shape the investment thesis.
Actuarial review for insurance teams
Review actuarial workbooks and regulatory filings directly in Excel. Claude validates formulas, flags anomalies, and drafts filing narratives while you retain sign-off on reserves.
Agent templates with flexible deployment
With agent templates for pitch books, credit memos, KYC screening, and fund accounting, teams can partner with Claude on real financial work. Available as plugins in Claude and Claude Code and as a cookbook for Claude Managed Agents.
Claude for Microsoft 365
Claude works in the surfaces you already use. Build and refine a model in Excel, turn it into a deck in PowerPoint, write up the memo in Word, and send a morning brief in Outlook. Claude is alongside you from start to finish.
Claude for Google Workspace
Put Claude to work in Google Docs, Sheets, and Slides so you can pull in market data, filings, and internal research straight from your sources. Open it from the sidebar and keep working where you already are.
Claude Code
Speed up software development and update legacy systems with Claude Code, the coding agent that works in your terminal. Build, fix, and ship projects faster without sacrificing transparency or control.
Platform
Integrate Claude’s AI directly into bespoke trading platforms and risk systems. Build agents that prepare KYC and underwriting work for your team’s review.
Claude for Financial Services is Anthropic’s offering for banks, insurers, asset and wealth managers, and fintech firms. It brings Claude’s models, apps, financial data plugins, and implementation support into one package. The goal is to help firms serve clients, analyze markets, and manage risk faster.
Finance teams can use Claude for Financial Services to practice due diligence, market research, competitive benchmarking, financial modeling with audit trails, and drafting investment memos and pitch decks. By role:
- Investment banking: pitch books, comps tables, and CIMs in PowerPoint and Excel.
- Commercial banking: credit memos, financial spreads, and covenant analysis in Excel.
- Asset management: IC memos, performance decks, and portfolio attribution.
- Insurance: reviews of actuarial workbooks and regulatory filings.
In each case Claude does the assembly, and the professional keeps control of the judgment calls.
Claude connects to pre-built data sources including LSEG, FactSet, S&P Global (Capital IQ), Morningstar, PitchBook, Moody’s, Dun & Bradstreet, Daloopa, Box, Databricks, and Snowflake. Firms can also connect their own internal data, and Claude cites its sources so teams can check the work.
Claude for Microsoft 365 runs inside Excel, PowerPoint, Word, and Outlook. It can read formulas, build and update models, edit slides, write memos, and send briefs without you needing to leave those apps.
On Team and Enterprise plans, we don’t train our models on your data by default.
Anthropic holds SOC 2 Type II certification, as well as others, so your team can verify the work before acting on it. Read full details or request specific resources here (opens in new tab).
There are three main ways to deploy Claude for Financial Services:
- Ready-made apps: like Claude Enterprise and Claude for Microsoft 365.
- Claude Code: for engineering teams, including updating legacy systems.
- The API: for building Claude into your own trading, risk, KYC, and underwriting systems.
Claude runs on AWS, Google Cloud, and Azure. It can be bought through AWS Marketplace.
Our team is here to support you if you need help deploying Claude for Financial Services. You get a dedicated financial services solutions team, tailored onboarding and training, and consulting partners such as Accenture, Deloitte, KPMG, PwC, and Slalom for enterprise-wide rollouts.
Claude for Financial Advisors connects to custodian, portfolio, planning, and CRM systems. A plugin covers onboarding, meeting prep, portfolio reviews, proposals, and compliance reviews with review steps and an audit trail built in.
Claude Cowork is now just Claude, so you don’t have to choose where to get work done. The update is rolling out to Pro, Max, and Ultra plans, with more to follow. If you’re on a different plan, you’ll be walked through the update in the product. We hope you enjoy the simpler experience. Read what changed.