Claude for government
Serve people better with AI built for government
Claude brings advanced AI into your government organizations with the security and compliance controls your mission requires.
“We’re about using [Anthropic] technology the California way: responsibly, transparently, and in service of people. AI should not replace the human work of government; it should help our workers move faster, solve problems more effectively, and deliver better results for Californians.”
“This partnership with Anthropic is an important milestone in Rwanda’s AI journey. Our goal is to continue to design and deploy AI solutions that can be applied at a national level to strengthen education, advance health outcomes, and enhance governance with an emphasis on our context.”
“Albertans trust their government with sensitive information, and it is our responsibility to protect it. By using AI to find and fix vulnerabilities across our systems, we accomplished in hours what would have taken years. This is what responsible government looks like in the AI era, and the best is still ahead of us.”
Local governments, national agencies, and international institutions rely on Claude.
Add capacity for your mission
Government teams have more work than headcount allows. Claude handles document review, research, drafting, case processing, and coding with reasoning your teams can review before they decide. That frees staff for the people and policies they serve.
Retire technical debt and legacy O&M
Most government IT spending goes toward keeping old systems running. Claude reads legacy codebases, documents them, and rewrites them in modern languages, so stalled modernization moves again and budgets shift from maintenance to new outcomes.
Safe to deploy and fast to approve
Claude for Government is delivered through a FedRAMP High authorized environment, so agencies build on an assessed package, not from zero. Claude is also available through Amazon Bedrock and Google Cloud Vertex AI. Capabilities reach the mission in weeks, not years.
Prompt
Using the attached district health reports and school enrollment data, identify the ten districts where cervical cancer screening rates and secondary school attendance for girls are both below the national median. Draft a brief for the Minister with the overlap, likely causes, and three joint interventions the two ministries could run together.
Attachments
- District_Health_Facilities_Q2_2026 4.2 MB XLSX
- School_Enrollment_2026 23.6 MB CSV
Turn department data into national programs
Join datasets across departments, see where health and education outcomes overlap, and draft briefs with interventions the departments can run together.
Modernize legacy technology
Update the COBOL backlog years ahead of plan. Claude Code reads legacy systems, documents unrecorded logic, writes tests, and moves modules to modern languages. Your engineers set the architecture and sign off on every merge. Best for agencies running decades-old benefit, tax, and case systems.
Fix vulnerabilities in mission systems
Find exploitable flaws before an attacker does. Claude scans mission codebases, ranks findings by how risky they are, and proposes fixes. Your security team approves every patch. Built for government cybersecurity teams.
Serve residents faster
Clear the backlog and answer residents the same day. A plain-language assistant handles questions on food assistance, health coverage, and housing support around the clock, and hands eligibility decisions and incomplete cases to a caseworker.
Build the next generation of government software
Ship agentic features into the products your organizations already use. Build on Claude to check applications against local code, draft decisions, and log every step for audit with a person reviewing before anything goes to the applicant.
Claude for Government
For federal, state, and local agencies, delivered in a FedRAMP High–authorized environment
API
Available on AWS GovCloud and Google Cloud with authorizations up to FedRAMP High
Claude Code and Claude Desktop
Available through your cloud. FedRAMP High follows your region
Claude Enterprise
Not FedRAMP authorized today. For government uses that don’t require it
Products and features
Claude for Government is Anthropic’s FedRAMP-High authorized product. It runs in the Claude Desktop app (Chat and Claude Code), connected to a dedicated government environment inside Palantir’s FedRAMP High boundary. It is available to U.S. federal, state, and local government agencies and to organizations that support government work, such as government contractors.
Government organizations can start using Claude for Government by submitting a request via the Contact Sales form (choose “Government & Public Sector” as your industry). Claude for Government is available to US federal, state, and local government agencies and qualifying public sector organizations.
To learn more or get started, see the Claude for Government administrator guide or contact our Sales team.
Claude Enterprise has robust enterprise-level security features that meet many standards of highly regulated industry and is appropriate for government uses that don’t require FedRAMP authorization.
Claude for Government is our FedRAMP-High offering. It includes admin-managed connectors (including Microsoft 365), web search, and skills, but it is not at full feature parity with Claude Enterprise. For example, there is no web based experience or mobile access.
Claude Code is now included in the Claude for Government Desktop app, and its sign-in and inference run through the FedRAMP High boundary.
Claude Cowork is now just Claude, so you don’t have to choose where to get work done. The update is available in Claude for Government. We hope you enjoy the simpler experience.
Read more about Claude Code and how Claude Cowork changed.
The Claude API can be used via Amazon Bedrock (in AWS GovCloud - FedRAMP High) and Google Vertex with Assured Workloads (FedRAMP-High). The Claude API from Anthropic (including Claude Platform on AWS) is not FedRAMP authorized today, so use Bedrock or Vertex when you need a FedRAMP environment.
For more information, see Claude on Vertex AI.
Our Claude for Government application typically receives new Claude models shortly after their commercial release. Administrators choose which models each user can access. See Model availability in Claude for Government for the current list.
For Claude in Amazon Bedrock in AWS GovCloud, AWS authorizes each model separately. See AWS services in scope for FedRAMP for the current list.
Claude Enterprise includes SSO, domain capture, SCIM provisioning, role-based permissions, audit logs, custom data retention, the Compliance API, and an option for US-only inference. The Team plan includes SSO and domain capture but not SCIM or audit logs. Claude for Government has its own admin portal with SSO, SCIM, seat tiers, spend caps, and an audit log. Security documentation, including SOC 2 Type II reports and ISO 27001 and ISO 42001 certificates, is available on the Trust Portal. Accessibility Conformance Reports (VPATs) for the Claude web and mobile apps are available on request.
In March 2026, the Department of War (DoW, also referred to as the Department of Defense) designated Anthropic a supply chain risk. That designation, as currently in effect following the court’s orders, applies to the use of Claude as a direct part of DoW contracts and subcontracts. It does not apply to other federal agencies, to state or local governments, or to commercial use. For DoW contractors, it does not limit their use of Claude outside their covered DoW work.
Anthropic is challenging the designation in court. On August 27, 2026, a federal court in the Northern District of California ruled that one supply chain risk designation was unlawful. On September 25, 2026, the D.C. Circuit, in a 2-1 decision, upheld a separate designation and denied our petition for review; we are evaluating next steps. Claude remains available to commercial and non-DoW customers, including through our cloud partners.
Learn more: Where things stand with the Department of War.
FedRAMP and compliance
FIPS 199 High Impact data and most CUI (Controlled Unclassified Information) can be processed in Claude for Government, which is FedRAMP High authorized.
For ITAR-controlled data, use Claude through Amazon Bedrock in AWS GovCloud (US).
For most other government agencies like State and Local handling PHI or PII, Anthropic offers a HIPAA-ready configuration for Enterprise and API customers, including the ability to sign a Business Associate Agreement (BAA).
You can learn more here:
- BAA details: Business Associate Agreements (BAA) for Commercial Customers
- HIPAA-ready plans: HIPAA-ready Enterprise plans
- Certifications overview (HIPAA, SOC 2, ISO 27001, ISO 42001): What Certifications has Anthropic obtained?
Claude for Government and Claude via Amazon Bedrock in AWS GovCloud and Google Vertex with Assured Workloads are all FedRAMP-High. Bedrock in the AWS US East/West regions supports FedRAMP Moderate. Claude Enterprise and the Claude API from Anthropic are not FedRAMP authorized today. However, we are pursuing FedRAMP Moderate authorization for Claude Enterprise through the FedRAMP 20x program, and we’re listed as “in process” on the FedRAMP Marketplace. We don’t have a confirmed timeline to share yet.
FedRAMP and DoD Impact Levels are certifications for cloud services (IaaS, PaaS, SaaS). AI models are software components, not cloud services. Claude models deploy within authorized environments, and customers maintain their compliance posture through the hosting platform.
Learn more here: Are Claude’s models FedRAMP authorized?
Please submit a request for the documentation package directly to FedRAMP using this FedRAMP Package Access Request Form.
Claude for Government’s FedRAMP High authorization is listed on the FedRAMP Marketplace under Palantir Federal Cloud Service – Supporting Services, because Claude for Government runs on Palantir’s FedStart platform.
See How do I find Claude for Government in the FedRAMP Marketplace? and Why is Claude for Government listed under Palantir?
Most CUI can be processed in a FedRAMP High environment via Claude for Government, Bedrock, or Vertex. For Claude Enterprise, a third-party NIST SP 800-171r3 attestation is available under NDA. It’s not a government authorization or a CMMC certification, so customers determine suitability: [Anthropic] 2026 NIST 800-171r3 Attestation Letter
No. Claude Enterprise and Claude Platform on AWS (the Claude API with AWS billing) are available on AWS Marketplace. Neither is FedRAMP authorized, and buying through AWS Marketplace doesn’t change a product’s authorization. Customers requiring FedRAMP compliance must use Claude for Government or access Claude models through FedRAMP-authorized CSPs (Bedrock GovCloud or Vertex Assured Workloads).
Claude Enterprise is not FedRAMP authorized, so agencies with criminal justice information (CJIS), federal tax information (IRS Publication 1075), or similarly restricted data typically use Claude for Government, or Claude through Amazon Bedrock in AWS GovCloud or Google Cloud Vertex AI with Assured Workloads, inside an environment their security team has approved.
Cloud service and pricing
Work with your Anthropic and AWS/GCP account teams. Claude is available as a managed service through Bedrock/Vertex. These links can help get you started:
Contact your AWS or Google Cloud account team for pricing and commitment requirements. Usage is typically pay-per-token through standard Bedrock or Vertex AI pricing, billed by your cloud provider.
AWS Bedrock: Amazon Bedrock pricing
Google Cloud Vertex AI: Cost of building and deploying AI models in Vertex AI
You can purchase either directly through Anthropic or through Carahsoft. Both options are available to government entities. Anthropic can sell directly, and/or resell/distribute via Carahsoft. Through Carahsoft, Claude is available on the GSA Multiple Award Schedule and cooperative contracts such as NASPO ValuePoint and OMNIA Partners (see Carahsoft’s current contracts). Commercial entities are not able to procure via Carahsoft.
Claude for Government is sold as prepaid usage in fixed increments, with no per-seat fee and a hard not-to-exceed cap. There is no seat minimum. Contact sales for pricing.
Claude Enterprise is $20/seat/month (billed annually), plus usage billed separately at standard API rates. There is a 20 seat minimum. See How am I billed for my Enterprise plan?
Other pricing plans are available here: Team and Enterprise plan pricing.
California state entities and local governments, including cities and counties, can buy Claude through the California Department of Technology’s (CDT) Statewide IT Shared Services (SITeS) program, under agreement STP-GENAI-26-ANTHROPIC with the applicable discounts. CDT administers the contract and owns eligibility determinations.
To place an order:
- Work with Anthropic’s public sector team to right-size your order and answer any product questions. Submit a Contact Sales form to begin this process.
- Complete Std. Form 20A (Statewide Telecommunications/IT Order Request), listing only the SKUs you need from Exhibit B of the contract (pages 25–26). The electronic form is at cadtprod.service-now.com/ostp.
- Submit Form 20A to CDT. State entities submit through the OSTP Intake portal. Local agencies email the completed form to CDTStatewides@state.ca.gov.
Learn more: California expands AI access across state government through Anthropic partnership
Trusted AI that supports your mission. Talk to our public sector team about the right deployment for your government.