Claude Science beta
Next

Introducing Claude Science, your research partner for rigorous science

Learn more

Transform healthcare from insight to action

Claude helps healthcare organizations move faster without sacrificing accuracy, safety, or compliance. Less administrative work, more time with the people you serve.

Get started
Contact sales

Your thinking partner

From health startups to enterprise organizations, teams innovate faster with Claude.

Prior Authorization Review

Request Summary

Patient: X23F2

Procedure: Robotic-Assisted Peripheral Lung Biopsy (CPT 32405)

Provider: Dr. Sarah Chen, Pulmonology Associates

Submitted: December 18, 2025

Validation Checks

Provider NPI

Status: ✓ Verified

CPT Code (32405)

Status: ✓ Verified billable

ICD-10 (R91.1)

Status: ✓ Verified

Coverage Policy

Status: ✓ LCD L38319 applies

Medical Necessity (LCD L38319)

Pulmonary nodule on imaging

Documentation: 2.3cm spiculated nodule, RUL

Status: ✓ Met

Tissue diagnosis warranted

Documentation: PET SUV 4.2, concerning for malignancy

Status: ✓ Met

Surgical candidate

Documentation: FEV1 78% predicted

Status: ✓ Met

Less invasive approach tried

Documentation: Prior bronchoscopy non-diagnostic

Status: ✓ Met

Recommendation

✓ APPROVE

All LCD L38319 criteria met. Provider verified.

Audit Trail

NPI lookup

  • Source: NPI Registry MCP

ICD-10 validation

  • Source: ICD-10 Database MCP

Coverage search

  • Source: CMS Coverage Database MCP

Documentation review

  • Source: Uploaded files

Prior authorization

Prior authorization reviews take hours of cross-referencing while patients wait. Claude flags documentation gaps, catches who's been overlooked, and drafts requests ready for review.

Appeal Review Summary

Lumbar Spinal Fusion L4-L5

Appeal ID: APL-2024-0284719 | Member: UHC-8847291 (62F)

Procedure: Lumbar spinal fusion L4-L5 (CPT 22612, 22630)

Provider: James Morrison, MD | Review Due: January 17, 2025

Original Denial

Code: MN-401

Reason: Insufficient documentation of failed conservative treatment

Policy Reference: Section 4.2.1

Code: MN-403

Reason: Required interventional treatments not documented

Policy Reference: Section 4.2.3

Gap identified: ESI #3 procedure note was missing from original submission.

Policy Criteria Review

Failed conservative treatment ≥6 months

Evidence: 9 months documented

Status: ✅ Met

Trial of ≥2 NSAIDs

Evidence: Naproxen, Meloxicam

Status: ✅ Met

Physical therapy ≥12 sessions

Evidence: 18 sessions, documented plateau

Status: ✅ Met

≥3 epidural steroid injections

Evidence: 3 ESIs with diminishing relief

Status: ✅ Met

MRI within 90 days

Evidence: 10/28/24 (51 days prior)

Status: ✅ Met

Functional impairment

Evidence: ODI score 44 (threshold: >40)

Status: ✅ Met

Recommendation

✅ APPROVE APPEAL

  1. ESI #3 procedure note now included — addresses primary gap from original denial
  2. All policy criteria met with supporting clinical documentation
  3. Progressive functional decline despite completed conservative pathway

Alternative Recommendations

Peer-to-peer review

Recommendation: Not required — documentation complete

Request additional records

Recommendation: Not required — all criteria addressed

Uphold denial

Recommendation: Not supported — gap resolved

Audit Trail

Original claim denied (MN-401, MN-403)

  • Date: 12/02/2024

Appeal received

  • Date: 12/18/2024

Recommendation: Approve

  • Date: 12/18/2024

Generated by Claude | Requires reviewer sign-off before member notification

Insurance claims appeals processing

Denied claims cost time and money for everyone. Claude helps providers build stronger appeals, and payers process them faster.

Care coordination and patient messaging triage

Sort hundreds of patient messages a day in seconds. Claude identifies urgent issues, drafts responses for routine questions, and routes the rest to the experts.

Clinical Documentation

Generated from visit recording | Dec 18, 2025 | 12:34 PM

Patient

[Name] | DOB: XX/XX/XXXX | MRN: 4892

Visit Summary

Chief complaint

Persistent cough and fatigue for 2 weeks

History of present illness

Patient reports dry cough beginning approximately 14 days ago, worsening over the past week. Associated fatigue and mild shortness of breath with exertion. Denies fever, chills, or night sweats. No recent travel or known sick contacts.

Physical Exam

Vitals: BP 128/82, HR 78, Temp 98.4°F, SpO2 97%

General: Alert, no acute distress

Lungs: Clear to auscultation bilaterally, no wheezes or crackles

Cardiac: Regular rate and rhythm

Assessment

  1. Acute bronchitis (ICD-10: J20.9) ✓
  2. Fatigue (ICD-10: R53.83) ✓

Plan

⚠️ REVIEW: Confirm benzonatate dosage - patient mentioned sensitivity to similar medications

☐ Benzonatate 100mg TID PRN cough x 7 days

☐ Rest and increased fluids

☐ Return if symptoms worsen or fever develops

☐ Follow-up in 2 weeks if not improving

Review Flags

⚠️ Medication: Confirm benzonatate dosage given patient history

⚠️ Billing: Verify E/M level matches documentation

Ready for signature: [Sign] [Edit] [Add addendum]

Connectors used: ICD-10 | NPI Registry

Generated in 47 seconds from 12-minute recording

Ambient scribing for clinical documentation 

With Claude's Developer Platform, health startups can build breakthrough products for medical scribing, chart reviews, and clinical decision support. Less time documenting, more time with patients.

Powering leading healthcare organizations

"We were drawn to Anthropic's focus on AI safety and Claude's Constitutional AI approach to creating more helpful, harmless, and honest AI systems."

Read story
Mike Reagin, Chief Technology Officer, Banner Health

"For the first time, our researchers can truly converse with our datasets - scrutinizing treatment patterns, understanding real-world disease trajectories, and generating novel insights that simply weren't accessible before."

Allison Candido, Chief Technology Officer, Flatiron Health

"Safety is non-negotiable in healthcare. Anthropic has been a clear leader in building models with strong safety foundations."

Read story
Justin Norden, MD and co-founder, Qualified Health

"With Claude's suite of LLMs, we deliver the quality to automate clinical documentation at scale, saving clinicians millions of hours annually and returning their focus to patient care."

Dhruv Parthasarathy, Chief Technology Officer, Commure

"Carta Healthcare's implementation of Anthropic models via Amazon Bedrock has allowed for rapid and secure deployment of the newest models. Unlocking our hybrid intelligence AI system that is turning into a complete re-invention of understanding a patient's medical record for clinical data abstraction."

Read story
Andrew Crowder, VP of Engineering, Carta Healthcare

"Commercial pharma teams are entering an era where real-time clinical intelligence and AI agents fundamentally change how therapies reach the right patients at the right time. Anthropic's models are unmatched in their reasoning capabilities and safety design. This collaboration accelerates our shared mission to ensure that clinical-grade agentic AI becomes a trusted, transformative force across global pharma."

Chris Mansi, MD, CEO and co-founder of Viz.ai

"We chose Claude, powered by Anthropic, for the strength of its model and its reputation for responsible AI. That balance of performance plus trust was a decisive factor."

Read story
Kyna Fong CEO & Co-Founder, Elation Health

"At Pair Team, we're building the safety net of the future. Claude is accelerating how we design and ship software across healthcare and public assistance and shaping our architecture toward fully autonomous agents. That's what allows us to scale high-quality care management to millions who've historically been left out."

Neil Batlivala, CEO, Pair

"Claude handles the complex healthcare workflows our teams deal with daily accurately and securely. Our engineers are shipping faster, our consultants are delivering insights with unprecedented speed. When you're serving 4,400+ healthcare organizations, that combination of capability and velocity is critical."

David Zito, President Performance Services, Premier

"Claude's Agent SDK has unlocked a step-change in how we operate—converting rigid research processes into adaptive, compliant agents that scale across our organization. Coupled with the exceptional performance of Claude's models, it's accelerated our ability to discover, build, and deliver value. And with Claude Code streamlining our end-to-end development workflow, we're seeing faster execution, better alignment, and a significant uplift in overall team productivity."

Dr. Thomas Kelly, Co-Founder and CEO, Heidi Health

"Claude lets us punch way above our weight in healthcare AI. It powers our clinical extraction engine, cuts implementation timelines, and gives our GTM team dev-level capabilities. The faster we build, the faster clinics get out of manual chart review and back to patients."

Zach Rosen, CEO & Co-Founder, Brellium

"Home-based care is becoming the center of gravity in healthcare but the infrastructure was never built for it. Powered by Claude, our frontier AI reimagines how care is coordinated, governed, and delivered outside the hospital, turning fragmented processes into intelligent systems that can scale with patients' needs."

Vijay Kedar, Founder & CEO, Tomorrow Health
Prev
0/5
Next
logo
logo
logo
logo
logo
logo
logo
logo
logo
logo
logo
logo

Claude connects to your healthcare ecosystem

Coverage policies, coding systems, and clinical guidelines, all in one place.

Explore connectors

Built for healthcare

AI you can trust

Claude is built on HIPAA-ready infrastructure with safety guardrails designed for healthcare. Answers can be traced back to the source, so you can verify before you act.

Powerful and contextual

Claude understands the complexity of medical coding, payer rules, and clinical decisions. It reviews your records and policies, then shows you where the answers came from. Work that took days now takes minutes.

Made for healthcare

Claude can connect to the data you need: CMS Coverage Database, ICD-10, NPI Registry, or PubMed. Sample skills give you a starting point to customize workflows with your organization's policies, data, and use cases.

Your partner in better care

We're investing in healthcare for the long term with a dedicated healthcare team, an expanding network of data partners like Function, HealthEx, Apple Health, Android Health Connect, and capabilities that grow with you.

Case study

Banner Health is tackling physician burnout with Claude. See how they built an AI platform that's helping physicians focus on patient care.

Read story
Case study

Qualified Health uses Claude to identify patients who qualify for life-saving treatments but would otherwise go undetected.

Read story
Case study

Elation Health reduced chart review time by 61% with Claude, helping primary care clinicians spend less time on documentation and more on patients.

Read story
Case study

Carta Healthcare uses Claude to reduce clinical data processing time by 66% while achieving 99% accuracy.

Read story
Prev
Next
Video

Tune in to watch Anthropic CEO and Co-founder Dario Amodei share his vision for AI in healthcare and life sciences, along with an executive customer panel.

Watch

Get started with Claude

Healthcare customers can access Claude via Claude for Enterprise and the Claude Platform. 

See pricing

Healthcare resources