Claude for Life Science Teams
Chase the science that was out of reach
Claude works through problems alongside your team with full citations and audit trails, from your first hypothesis to the final submission.
“AI is the single most powerful opportunity BMS has to accelerate our mission for patients. Claude gives us the agentic capabilities, pace of innovation, and security to unlock decades of siloed knowledge for every employee – and to operate fundamentally different as a company in the next decade of biopharma.”
“At Genentech, Claude is helping us reshape day-to-day scientific research and lay the foundation for the autonomous labs of the future. By bringing Anthropic’s frontier reasoning models into our lab workflows, we’re building the infrastructure for autonomous, closed-loop discovery—so our scientists can design, execute, and iterate better and faster than ever to deliver more breakthroughs for patients.”
“In our business, speed matters because patients are waiting for new medicines. That urgency is why we’re using Claude to enhance productivity across our company. By connecting Claude to trusted resources like PubMed through MCP, we’re accelerating literature reviews that once took days, freeing our teams to focus on what matters most: advancing the science and technology that help bring life-transforming medicines to patients in need.”
“The clinical trial of 2030 will be designed by AI, managed by intelligent agents, and continuously optimized in ways that are simply beyond human bandwidth at scale. We’re not waiting for that future — we’re building it now. This is possible partnership works because Evinova and Anthropic are aligned where it matters most: AI in clinical development must be safe, explainable, and accountable. Pairing safety-first frontier AI capability with deep industry transformation experience is what pharma has been waiting for — and what patients deserve.”
“Claude plays an important role in how AbbVie operates—powering our Intelligent Medical Insights to better serve healthcare professionals and anchoring the agentic AI ecosystem behind a rapidly growing set of use cases. With Claude Enterprise, we are now exploring ways to scale that foundation across all of AbbVie to accelerate our mission of delivering innovative medicines to patients around the world.”
“Cepheid, a Danaher company, is using Claude to accelerate how its assay development team drafts and refines regulatory documentation for diagnostics in development—benefiting more patients by moving faster than a traditional release cycle. For the current Ebola outbreak, we're relying on our Xpert Hemorrhagic Fever test which detects the Ebola Bundibugyo strain. Partnerships like the one with Anthropic help Danaher and its operating companies accelerate ideas to impact.”
“At AstraZeneca, AI is a defining force reshaping how we operate across R&D end-to-end. Through R&D powered by AI, we can derive deeper biological insights that help us push the boundaries of science to deliver life-changing medicines, including novel approaches for patient selection. Claude's commitment to mechanistic interpretability provides a safe, secure, and steerable model to empower our science-first approach.”
“By reducing manual burden and enabling greater scale across our operations, our partnership with Anthropic will empower our teams to focus more time on high-value scientific and strategic work, with the goal of accelerating our path to patient impact.”
“Veeva AI is industry-specific agentic AI that leverages Veeva's deep applications, data, domain expertise, and Anthropic's Claude. This unique combination allows us to bring the transformative promise of AI to life sciences at scale.”
“Opus 4.5 is an incredible model and a great choice for computational biology. The model is excellent at coding, reasoning about biology, and understanding scientific figures.”
“Commercial pharma teams are entering an era where real-time clinical intelligence and AI agents fundamentally change how therapies reach the right patients at the right time. Anthropic's models are unmatched in their reasoning capabilities and safety design. This collaboration accelerates our shared mission to ensure that clinical-grade agentic AI becomes a trusted, transformative force across global pharma.”
“Broad Institute scientists pursue the most ambitious questions in biology and medicine, and we create and share tools to help empower scientists everywhere. We’ve been working closely with Manifold on the next generation of the Terra.bio platform—Terra Powered by Manifold. Among the most exciting of these upgrades are AI agents built on Claude that enable scientists to carry out tasks at an entirely new scale and efficiency and explore scientific domains in previously impossible ways.”
“AI in R&D only works through an ecosystem. Anthropic is doing this right, bringing together the best technologies while putting access, governance, and interoperability first. Benchling is uniquely positioned to contribute. For more than a decade, scientists have trusted us as the source of truth for experimental data and to modernize their workflows. Now we're building AI that powers this next chapter of R&D.”
“Claude, paired with internal knowledge libraries, has become integral to Sanofi’s AI-driven transformation and is used by the majority of Sanofians on a daily basis within our internal Concierge app. We are seeing significant efficiency gains across the value-chain by optimizing our processes, while our enterprise-wide deployment has enhanced how our teams work. This collaboration with Anthropic augments human expertise to deliver life-changing medicines faster and more effectively to patients worldwide.”
“Claude Code has become a powerful accelerator for us at Schrödinger. For the projects where it fits best, Claude Code allows us to turn ideas into working code in minutes instead of hours, enabling us to move up to 10x faster in some cases. As we continue to work with Claude, we are excited to see how we can further transform the way we build and customize our software.”
“At Manifold, our mission is to power faster, leaner life sciences. Building with Claude has enabled us to develop AI agents that translate questions in the semantic space of scientists to execution in the technical space of specialized datasets and tools. Together, we’re transforming how life sciences R&D will happen in the years ahead.”
“At PwC, we believe responsible AI isn’t just a technology opportunity—it’s a trust imperative. We’re proud to pair our deep sector insight with Claude’s agentic intelligence to reimagine how clinical, regulatory, and commercial teams operate. Together, we’re not just streamlining processes—we’re elevating quality, accelerating discovery, and building systems where confidence scales alongside innovation.”
“When we set out to create an AI agent that could automate bioinformatics analyses, we focused on three key factors to decide what model provider to use: top-ranking at software development, aligned with life sciences, and support for startups. We evaluated half a dozen platforms, and it became clear that Claude was the standout leader. We’re excited to continue this collaboration and bring cutting-edge AI Agents into the world of biotech research.”
“Claude has been an invaluable progress multiplier for Axiom as we build AI to predict drug toxicity. We’ve used billions of tokens in Claude Code, and use it to write many of our PRs. More recently, Claude agents with MCP servers have become core tools for our scientific work. With the right MCPs, Claude agents can directly query databases and storage services to interpret, transform, and test correlations in data, and help us identify what data and features are most useful for predicting clinical drug toxicity.”
“At EvolutionaryScale, we’re building next-generation AI systems to model the living world. Anthropic’s frontier models accelerate our ability to reason about complex biological data and translate it into scientific insight, helping us push the boundaries of what’s possible in life science discovery.”
“Claude has become the connective tissue across Sanofi. Our internal assistant, Concierge, is powered by Claude and used every day by roughly 60,000 employees — spanning every business unit from R&D to HR to engineering. For our highest-value work, Claude’s models have consistently proven to be the best, and adoption has grown faster than anything we’ve ever deployed.”
AI you can verify
Claude is designed with verification in mind and built with biosafety guardrails. When you connect to PubMed, bioRxiv, and research databases, claims are traced to their source, so teams can verify before they act.
Built for scientific complexity
Analyze genomic data, synthesize hundreds of papers, and design experiments. With Opus 4.8, Claude shows notable improvements in biology benchmarks including BioPipelineBench, single-cell RNA analysis, and structural biology.
Made for R&D
Claude Science is designed for scientific discovery across research, publication, and analysis. Connect to scientific databases for accurate work.
Prompt
Use the scRNA-qc skill to perform QC and filtering on my raw_feature_matrix.h5 file. Apply standard filtering thresholds: min 200 genes per cell, max 6,000 genes per cell, max 15% mitochondrial content. Generate an HTML QC report with UMAP visualization, filtered h5ad file, and metrics CSV showing cells retained vs filtered.
Plugins

Bioinformatics analysis
Process genomic data with validated bioinformatics pipelines through Claude Science. Claude connects to 10x Genomics and Benchling, then delivers annotated, reproducible reports you can share with cross-functional teams without needing to provide complex code.
Research synthesis
Survey hundreds of papers in hours instead of weeks. Claude synthesizes findings across PubMed, bioRxiv, and proprietary databases, identifies contradictions, and generates testable hypotheses with verifiable citations tailored to your research questions.
Clinical trial protocols
Draft clinical protocols with built-in regulatory cross-referencing. Claude researches FDA guidances, analyzes comparable trials on ClinicalTrials.gov, and generates structured protocol drafts ready for review with biostatisticians and regulatory affairs.
Regulatory affairs
Compile structured submissions from clinical and preclinical data with automatic cross-referencing against FDA guidance. Claude flags gaps in your regulatory package before anything ships.
Legacy code modernization
Build life sciences software faster with Claude Code. Claude helps engineers navigate legacy scientific codebases, write robust code for GxP-regulated environments, and catch compliance issues in PR reviews before they ship.
Claude Science works through your research like a skilled biologist, running analysis and tracing every step. Spend less time stitching pipelines together, and more time on science.
Claude Code
Accelerate bioinformatics pipelines and validate scientific software under GxP requirements. Turn computational biology challenges into working code in minutes.
Claude Cowork
Automate routine lab workflows and data processing tasks. Cowork handles repetitive work like data entry and file management so scientists can focus on discovery.
Claude for Microsoft 365
Refine a clinical study in Word, update trial data in Excel, build research presentations in PowerPoint, and do team coordination in Outlook. Claude carries context across it all.








Claude connects to your research ecosystem
Literature, lab notebooks, and analysis platforms, all working together in one place.
Pro
For everyday productivity
- Life sciences plugins and skills
- Access to file creation (docs, slides, spreadsheets, and PDFs)
- Access to research
- Access to Claude Code
- Life sciences guides and docs
Max
Get the most out of Claude
Everything in Pro, plus:
- 5x Pro usage every 5 hours and every week*
- Higher output limits for all tasks
- Early access to advanced Claude features
Usage limits (opens in new tab) apply. Prices shown don’t include applicable tax. Price and plans are subject to change at Anthropic's discretion.
The Team plan for research labs is now available for nonprofits and academic institutions.
Team
For collaboration across organizations
- Life sciences plugins and skills
- Access to file creation (docs, slides, spreadsheets, and PDFs)
- Single sign-on (SSO)
- Central billing and administration
- Includes Claude Code
- Life sciences guides and docs
Enterprise
For businesses operating at scale
Everything in Team, plus:
- More usage*
- HIPAA-ready infrastructure (added cost)
- Enhanced context window
- Compliance API for observability and monitoring
- Single sign-on (SSO) and domain capture
- Custom data retention controls
Usage limits (opens in new tab) apply. Prices shown don’t include applicable tax. Price and plans are subject to change at Anthropic's discretion.
The Team plan for research labs is now available for nonprofits and academic institutions.
