Claude for Nonprofits
Ask more of what’s possible
Claude helps nonprofits turn limited resources into lasting impact. Fund your mission, change how your organization runs, and build new tools or services for the communities you serve, with the security and trust your work depends on.

“We think of Claude as a research fellow who never gets tired. With its help, our one-person government affairs team has turned our analysis of more than 750 state anti-trafficking policies into recommendations local advocates can take to their legislators to close gaps that leave people vulnerable.”

“At Best Friends, we’re always looking for ways to remove barriers so our teams can focus on saving lives. Being part of Anthropic’s design partner circle gave us the opportunity to help shape tools around real nonprofit challenges, and I was impressed by how quickly Anthropic incorporated feedback and translated it into practical improvements that can help organizations increase their impact.”

“We want to use AI effectively at Braven, and Claude is a key lever in how we’re getting there. Everyone has access, we ran our own training, and our IT team built Claude skills the whole organization now shares. We believe the best way to harness AI for good is to use it ourselves and constantly test and learn what works and what doesn’t.”

“With a team smaller than a soccer squad, turning thousands of citizen suggestions into credible government policy is no easy feat. Claude Code helped us rapidly prototype and iterate on a tool that turns feedback from WhatsApp, voice notes and forms into traceable, clustered reports—so governments can see not just aggregated suggestions, but the voices that ultimately shape public policy.”

“Claude turned our staff retention report into a polished board deck, and the process of refining it felt collaborative and engaging. When the board came back with follow-up questions, we had clear answers ready in about 15 minutes, work that would otherwise have taken far longer.”

“At Colnodo, we use Claude to build a platform containing global information on Community-Centered Connectivity Initiatives, to improve the monitoring of our projects, and to take on much more than we were previously able to, all while helping to bring internet access to rural communities in Colombia.”

“Claude Code has helped me pull trustworthy information on crises and our response into up-to-date documents. These are being incorporated in our operational decision-making and have contributed to significant fundraising successes.”

“The donor correspondence sounded like us. Rather than repeating the same proposal a third time, Claude suggested a more accessible starting point for the partnership. We also value the option to tailor a skill to how our organization works, which addresses the concern that AI doesn’t know us.”

“We connected 25 years of grantmaking into one knowledge graph that anyone across the foundation can explore using conversational AI.”
“Claude helps us find savings we’d never have spotted on our own. We used it to show one of our partner agencies what it was paying at retail compared with buying through us, and that agency now spends 40% less to feed the same neighbors. Claude is making us a much better steward of every dollar.”

“Claude gives us in half an hour what once took an analyst ten days, finding the needles in our haystack of data, like where women are having to cross borders to access care. These insights reveal unmet need and help us bring high-quality, life-changing care closer to the women who need it most.”

“We tested every skill and gave Anthropic candid feedback, including that the first version assumed a small US charity. The next version handled a job posting for a role in Bogotá with Colombia’s context in mind. Seeing our input reflected so quickly matters to a global organization like ours.”

“For Start Early, AI is a tool that supports the people who carry out our mission. Claude first helped our staff save time on tasks like formatting. The nonprofit skills take that further, offering a vision of how AI can support whole workflows instead of single tasks. That gives our teams a strong starting point and opportunity for more time to focus on advancing outcomes for children and families.”

“Good investor engagement starts with understanding what a funder is working toward. The nonprofit skills in Claude have been a helpful administrative tool, helping us find funding opportunities, connect a funder’s goals to our programmatic work and pull relationship history from our CRM. This allows our team to spend more time on strengthening the relationships that advance StriveTogether’s mission of helping every child succeed from cradle to career.”

“We built Rumi with Claude so every teacher can have a coach in their pocket. Turning a national curriculum into a year of daily lessons used to take expert teams years. Our agents now do this in a week, then coach teachers daily in their own language. 95% of teachers rate the lesson plans as useful. We support 16,000 teachers and 418,000 learners across 6 countries, and Rumi is open source so others can use it too.”
Designed in collaboration with nonprofits, so you can accelerate the work that matters most on day one.
More for the mission
Get Team and Enterprise plans for collaboration at nonprofit rates, with the deepest discounts for nonprofits in low and middle-income countries.
Expertise, now in reach
With Claude, small teams can bring expertise in-house, take on problems you used to pass up or pass along, and focus on work only you can do.
Safe for the people you serve
Keep the trust your community places in you: advanced permissions, no training on data by default, security compliance, and decisions that stay with your team.
The Claude for Nonprofits plugin comes installed for every verified nonprofit. Start by giving Claude your organization’s context, then use ready-made skills for marketing, hiring, fundraising, and donor relations.
Set up Claude responsibly with security, governance, and context
Map where files and records live, teach Claude how your organization writes, and tell staff what your AI policy allows. Your data isn’t used to train our models by default.
Reach more people, in your voice
Plan a campaign for the team you have, draft in your organization’s voice, turn a report into a deck, and get a second read before anything goes out.
Build the team behind the mission
Write the job post, interview guide, and scoring rubric, plan a new hire’s onboarding, and answer staff questions from your own handbook.
Manage funding
Find funders, get a breakdown of any grant call, and draft proposals from your own material, then follow through with meeting prep, thank-yous, and reports.







Connect Claude to the tools you already use
Work across Salesforce, your productivity suite, and nonprofit-specific plugins like Blackbaud, Benevity, and Candid, all in one place.
Help your team feel confident using AI, no technical background required. Explore courses and tutorials for nonprofits, free of charge.
Organizations with up to 150 seats can get started now by verifying nonprofit status with Goodstack. Larger organizations can get help from our team.
Team
For organizations purchasing 2-150 seats
Nonprofit standard
$8/user
Per month
Nonprofit access
$3/user
Per month. For nonprofits based in low- or middle-income countries (opens in new tab)
- Claude for Nonprofits skills, pre-installed
- Nonprofit plugins
- Single sign-on (SSO) and domain capture
- Includes Claude and Claude Code
- Access to file creation (docs, slides, spreadsheets, and PDFs)
- Central billing and administration
- Nonprofit guides and docs
- Minimum 2 seats
Enterprise
For organizations operating at scale
Everything in Team, plus:
- More usage*
- Enhanced context window
- Compliance API for observability and monitoring
- Single sign-on (SSO) and domain capture
- System for Cross-domain Identity Management (SCIM)
- Custom data retention controls
Usage limits (opens in new tab) apply. Prices shown don’t include applicable tax. Price and plans are subject to change at Anthropic’s discretion.
Claude for Microsoft 365
Claude works in Excel, Word, and PowerPoint. Turn a program budget into a board deck, or a grant report draft into a finished document, inside the files your team uses every day.
Claude for Google Workspace
Bring Claude into Docs, Sheets, and Slides to build grant budgets, draft appeals, and update board slides where your team already collaborates.
Claude Code
Nonprofits with data and tech teams can clean up datasets, update older systems, or build dashboards with the coding tool developers at Code the Dream and Direct Relief use.
Claude Platform
Build new tools and services for the people you serve, like a curriculum coach for teachers or round-the-clock support for patients, on the Claude Platform.
Claude for Nonprofits is more than discounted access to Claude. It’s the same frontier AI the world’s largest organizations run, set up for how nonprofits work and built with nonprofits. It brings together nonprofit pricing, skills and plugins for work like fundraising, marketing and hiring, free training, and a network of partners, so your team has a clear path from first login to real impact on your mission.
The plugin is a set of skills and integrations built with ~30 nonprofits in our design partner circle, and it comes pre-installed for every verified nonprofit. Its 14 skills cover four areas. Knowing your organization: a map of where your records live, your voice guide, and answers from your AI policy. Marketing: campaign planning, content review, and decks. Your team: job posts and interview guides, new-hire onboarding, HR policy answers, and board recruitment. Fundraising: funder and grant research, proposal writing, grant reporting, and donor and funder relations.
Nonprofit pricing is open to registered 501(c)(3) organizations and their international equivalents, as well as K-12 public and private schools. Certain mission-based healthcare providers are also eligible, including independent Critical Access Hospitals, Rural Emergency Hospitals, Federally Qualified Health Centers, and Rural Health Clinics.
It depends on your plan. Enterprise customers are verified directly by our nonprofit sales team during the sales process. Team plan customers complete a quick (~2-3 minute) verification through our partner Goodstack. Once approved, you’ll get an email to finish setup with the discount already applied.
Claude for Nonprofits plans include advanced permissions that help you protect who can access data, and enterprise-grade security. Plans are configurable to meet SOC 2 Type II, ISO 27001, ISO 42001, and CSA Star compliance needs. For more details, visit trust.anthropic.com (opens in new tab).