Claude for sales

More pipeline, less prep work

Claude handles the tedious work behind every deal, so sales teams spend more time with customers. 

Contact sales
Try it now

Why sales leaders choose Claude

Sales reps get time back for customers and closing deals every week.  Managers get a forecast they can defend.

Polished content, ready for review

Claude returns account briefs, proposal decks in your template, and Friday forecasts ready for review with citations linked to sources.

Connect to your revenue stack

Claude connects to tools like Salesforce, HubSpot, Gong, Fireflies, Clay, ZoomInfo, Apollo, Outreach, Docusign, and your email and calendar so you don’t have to copy-paste, switch tabs, or re-explain context.

Your plays and methodology, built in

Start from the Sales plugin's ready-made skills: account research, call prep, call summaries, pipeline review, and forecasting. Add your playbooks and frameworks so everyone does their best work.

Security and controls revenue leaders expect

Get Enterprise security, full audit trails, and no training on your data by default on Team and Enterprise plans. See how sellers adopt Claude and what it costs.

Announcing Salesforce in Claude (beta)

Claude works from a seller's book of business with 37 pre-built skills, covering everything from renewal prep to meeting follow-up. Every action lands back in Salesforce under the seller's existing permissions.

Learn more
Watch video
Next

What sales teams hand off to Claude

Your team starts from ready-made sales skills, adds its own plays and qualification framework, and hands off work like this.

Account Brief: Lakeshore Industrial Group

Prepared September 1, 2026 · Account owner: Marcus Nguyen · NYSE: LIG · Renewal: March 2027

Snapshot

Cleveland-based industrial equipment maker and distributor; ~11,400 employees across Fluid Systems, Automation, and Aftermarket Services (FY2025 Form 10-K). FY2025 revenue $3.2B, up 6% year over year; Automation is the fastest-growing segment at +14% (10-K, p. 38).

What changed in the last 90 days
  • Jul 14 — Acquiring Danvers Automation for $410M; close expected in Q4.
  • Aug 6 — Q2 revenue of $842M beat guidance; full-year outlook raised to 7–8%.
  • Aug 19 — Elena Barna named CIO, tasked with consolidating 40+ plant systems (Manufacturing Dive).
  • Risk flag — Precision-sensor supply constraints cited as a margin risk (Q2 Form 10-Q, Item 1A).

Where we stand
  • 240 seats live in Aftermarket Services; $186K ARR; renews March 2027.
  • Expansion opportunity: 600 Automation seats, ~$310K, Stage 3 (CRM · Opp #4482).
  • June 18 QBR: champion Fatima Davis cited 30% faster claims turnaround; asked for a security review.

Opportunities and risks
  • Danvers integration: consolidation is the wedge for the Automation expansion — propose at Q4 close.
  • New CIO: Barna owns the consolidation budget; no relationship yet.
  • Spending review: company-wide procurement pause runs through Q3 close. Reg. (EU) 2024/1689, Art. 10(3)

Next steps

  • Deliver the security review package from the June QBR within two weeks.
  • Re-scope Opp #4482 to add Danvers seats once the acquisition closes.
  • Get introduced to Elena Barna via Fatima Davis before Lakeshore's October planning cycle.

Account briefs and plans

Ask Claude to research an account across the web, filings, news, and your CRM. Get a one-page brief or a full account plan in your team's format, every fact linked to its source, ready before the first call.

ma diligence dashboard

Get a daily brief every morning

A scheduled Claude task reads your calendar, finds each external meeting, and sends a brief to Slack: attendee bios, your last email threads, open opportunities in HubSpot, recent company news, and three talking points.

monte carlo convergence chart

Build customer-ready proposals from call notes

Claude for PowerPoint builds the proposal in your template from the Gong transcript, the account brief, and your pricing. Claude for Word drafts the RFP response from your answer library with tracked changes for review.

billing overview

Support pipeline review and weekly forecasts

/sales:pipeline-review pulls the team's open opportunities, flags stalled deals, stage-age outliers, and missing next steps, and /sales:forecast produces best, likely, and worst case with one action per at-risk deal, in the format leadership expects.

regulatory compliance dashboard

Get follow-up and notes after every call

/sales:call-summary turns the Gong or Fireflies transcript into the follow-up email, next steps, and structured CRM fields: use case, competition, decision process, and risks. Reps review and send; the record stays current without an evening of data entry.

“With Salesforce in Claude, our sellers turn live data into meeting briefings in seconds instead of hours. As our sales team grows, every new rep starts with a full picture of the law firms we serve.”

David Eckstein, Chief Financial Officer

“With Salesforce in Claude, sellers can start the day with the pipeline review already done and the account history already there. That time goes straight back into customer conversations.”

Alexa Vignone, President and Chief Revenue Officer
Prev
0/5
Next

Build sales agents or products

Embed Claude into your sales platform or product through the API and Agent SDK.

Learn more

Plug into your tools

Connect Claude to CRM, engagement, and conversation-intelligence workflows through MCP.

Run work in parallel

Build specialized subagents for tasks like account enrichment, call scoring, and outreach drafting.

Deploy with controls

Run in sandboxed containers with credential isolation, network controls, and audit logging supported by the SDK.

Products that raise the bar for sellers

Claude Tag (beta)

Like a shared teammate for your team in every deal channel, you can tag @Claude to catch up on where deals stand, pull what the customer asked for on the last call, or draft mutual action plans. Sellers and managers work from the same context. Bigger jobs like a quarterly business review run in the background and can be shared in a thread.

Learn more

Claude for Microsoft 365

Proposal decks in your template with editable charts, quota and comp models with real formulas, and RFP responses with tracked changes, without leaving Microsoft Office 365. Context carries across the apps and your Outlook threads.

Learn more

Sales Plugin

Ready-made skills for account research, call prep, call summaries, competitive intelligence, pipeline review, and forecasting, configurable to your methodology, stages, and templates.

Learn more
logo
logo
logo
logo
logo
logo
logo
logo
logo
logo
logo
logo
logo
logo
logo

Claude works with your tools

Connect your CRM, call intelligence, enrichment, engagement, and e-signature to operate from one place.

Explore connectors

Sales resources

FAQ

Yes. Claude connects to Salesforce through Salesforce's connector and to HubSpot through the HubSpot connector.

Yes. /sales:call-summary turns a Gong or Fireflies transcript into the follow-up email, next steps, and structured CRM fields: use case, competition, decision process, and risks. Reps review and send, and the record stays current.

/sales:pipeline-review pulls the team's open opportunities and flags stalled deals, stage-age outliers, and missing next steps. /sales:forecast produces best, likely, and worst cases with one action per at-risk deal, ready for the forecast call.

Claude comes with enterprise security and full audit trails, and does not train on your data by default on Team and Enterprise plans.

Prev
Next

See what Claude does for sales teams

Whether you're a sales team that wants every rep prepared for every call or a revenue org rolling Claude out across sales, success, and RevOps, we can help you figure out where to start.

Contact sales
Try it now