Claude for K-12 teachers

Get back to why you started teaching

US K-12 educators and districts get free access to premium Claude features, like teaching skills and a connection to evidence-based curricula, aligned to state standards. Schools and district leaders can bring Claude for Teachers into one workspace with enterprise-level features like role-based access controls and SSO, all at no cost.

More time with your students

Ask Claude for a lesson or quiz and it drafts in minutes. You review, adjust, and decide what’s right for your class and get back time to teach.

Grounded in standard curricula

You can connect to Learning Commons, which gives Claude access to academic standards across all 50 states and grounds lesson plans in evidence-based curricula.

Built to protect student data

No model training on your content by default and student data stays protected.

Ready for your school or district

Schools and district leaders can give every educator Claude for Teachers under accounts they manage, with enterprise-level features like role-based access controls, SSO and K-12 Terms.

Prompt

Plan a 45-minute 7th grade math lesson on solving two-step equations. I teach from Illustrative Math and my students have mastered one-step equations. Create student materials that include a do-now, worked example, and exit ticket. Prepare a presentation I can give in class tomorrow.

Plan a lesson based on real curriculum — interactive demoInteractive demo — open this page on a larger screen to try it

Plan a lesson based on real curriculum

Create new lesson plans, or update existing files on your desktop using Cowork. Claude draws on Learning Commons for state standards and materials from Illustrative Mathematics and OpenSciEd.

Connected to services you trust

Claude connects to trusted curriculum sources so you can build lesson plans grounded in your state’s standards.

AI fluency for pK-12 teachers

Access AI Fluency courses co-created with Teach For America and a train the trainer module co-created with the American Federation of Teachers. It’s model-agnostic and practical, includes which classroom tasks AI is suited for, and how to use it responsibly with students in mind.

Protecting student data matters. Claude for Teachers is built to meet that bar.

Your data doesn’t train our models

Training is off by default for every verified educator account. Your conversations stay yours.

Built with FERPA in mind

Educator accounts include FERPA-aligned terms. District accounts include school or district-wide K-12 terms and data privacy agreement.

Informed by the AFT Gold Standard

Built to the privacy standard set by the American Federation of Teachers for student data protection.

  • “We’ve been working with Anthropic on a Gold Standard that sets out industry best practices for safety and privacy in K-12 education. It’s important that Anthropic is committing to these principles in their new Claude for Teachers — a tool designed by and for educators to assist them instructionally and hopefully give them more time for the human relationships at the heart of learning.”

Claude Cowork

Cut down on repetitive work. Set a task up once and Claude handles it on a schedule in Cowork: newsletters, lesson folders, resource lists.

Claude Design

Turn lesson ideas into polished materials. Describe a handout, slide deck, or worksheet and Claude builds a design draft. You edit and share what’s right for your class.

Claude in Chrome

Research anything without copying and pasting: Claude reads pages on the web in Chrome, pulls the information you need, and compiles it while you work on something else.

Claude Skills

Lesson planning and differentiation Skills are already built in. But you can further customize your own Skills — a rubric, your report-card format — and Claude follows it every time.

  • “As a 9th grade educator seeking tools to reinforce humanist learning, Claude has demonstrated a keen eye towards identifying learning strategies. From classroom simulations to the intricacies of lesson planning, strategic application of Claude's educational tools lets teachers stay in command of the classroom and across systems!”

  • “Claude sparked my interest even more when it used the de-identified student assessment data I inputted to help me create goals that my upcoming students should focus on over the summer.”

  • “My favorite thing about Claude is how it leads with curiosity. It accomplishes tasks more thoroughly and naturally because it will ask you questions to get it right. I have been amazed at the thoughtful output for our end of year awards. It not only created the award certificates but a really fun and funny presentation to go along with it.”

Claude for Higher Education

Support university students with tools to engage them in deeper critical thinking.

For US K-12 teachers

Serving verified teachers across US school systems

Free

  • Free account with access to premium Claude features
  • Skills for teaching workflows
  • Connectors to evidence-based curriculum (including Learning Commons)
  • Models are never trained on your conversations

For US K-12 schools and districts

Bring Claude for Teachers to every educator

Free

  • Claude for Teachers for every educator on your school or district domain
  • Centrally managed accounts with enterprise-level features like role-based access controls and single sign-on
  • K-12 terms and student data privacy agreement
  • Models are never trained on your conversations

Sign up by June 30, 2027 for your full year of free access.
*Extra usage limits apply. Prices shown don’t include applicable tax. Price and plans are subject to change at Anthropic’s discretion.

Claude for K-12 Teachers | Claude by Anthropic